# Launch demos

Demos shown at model launches, with the exact prompt and setup so you can reproduce them. Organised as `launch-demos/<model>/<demo-name>/`.

Entries are added on or after launch day and only ever reference publicly available models. Each follows [`_template/README.md`](../_template/README.md) and links to a transcript where one can be shared.
